# SessionStore reference adapters

> **Reference implementations for interface validation. Not packaged, not maintained as production code.**

Reference [`SessionStore`](../../src/claude_agent_sdk/types.py) implementations
— copy into your project, install the backend client, validate with
`run_session_store_conformance`.

These adapters live in `examples/` (not `src/`) so the SDK package stays free
of heavyweight optional dependencies. They are imported and exercised by the
test suite to prove the `SessionStore` protocol generalizes beyond the
in-memory default. Each adapter here passes the full 13-contract conformance
suite.

## Validating your own adapter

When you copy an adapter into your project (or write a new one), assert it
satisfies the protocol's behavioral contracts with the shipped conformance
harness:

```python
import pytest
from claude_agent_sdk.testing import run_session_store_conformance

@pytest.mark.anyio
async def test_my_store_conformance():
    await run_session_store_conformance(lambda: MyStore(...))
```

## Running the example tests

Install the optional `[examples]` dependency group, then run the unit tests
(they `importorskip` so default CI is unaffected if the group isn't installed):

```bash
pip install -e '.[dev,examples]'
pytest tests/test_example_s3_session_store.py \
       tests/test_example_redis_session_store.py \
       tests/test_example_postgres_session_store.py -v
```

S3 and Redis have in-process mocks (`moto`, `fakeredis`); Postgres is
live-only. The live e2e suites for all three skip unless the corresponding
`SESSION_STORE_*` env vars are set — see each section below.

## Production checklist

These adapters are reference code. Before running one in production, work
through the relevant items below.

### All adapters

- `run_session_store_conformance` proves *correctness*, not *resilience* —
  load-test your adapter under your expected throughput.
- `append()` failures are logged and emit a `MirrorErrorMessage`; they never
  block the conversation. Monitor for these so silent mirror gaps don't go
  unnoticed.

### S3

- Required IAM actions on the bucket/prefix: `s3:PutObject`, `s3:GetObject`,
  `s3:ListBucket`, `s3:DeleteObject`.
- Part-file ordering uses the **client-side wall clock**. Multiple writer
  instances with clock skew >1s may produce out-of-order `load()` results. Use
  NTP or a single writer per session.
- Consider S3 lifecycle policies for retention — the SDK never auto-deletes.
- For sessions with >1000 part files, `load()` paginates correctly but latency
  grows linearly; consider periodic compaction.

### Redis

- Set `maxmemory-policy noeviction` (or use a dedicated DB) — eviction will
  silently drop session data.
- Lists are unbounded; implement TTL via `EXPIRE` in a subclass if needed.
- Redis Cluster: keys with the same `{project_key}:{session_id}` prefix should
  hash to the same slot — wrap in `{...}` hash tags if using Cluster.
- If you derive `project_key` or `session_id` outside the SDK, ensure they
  cannot contain `:` (the key separator) — collisions would mix data across
  keys. The SDK's own `project_key_for_directory()` and UUID session IDs are
  already safe.

### Postgres

- Size the `asyncpg` pool ≥ expected concurrent sessions; don't share a pool
  with request-handler code that holds connections.
- `jsonb` reorders keys — contract-safe, but don't byte-compare entries.
- Add a retention job (`DELETE WHERE mtime < ...`) — the table grows
  unbounded.

---

## S3 — `s3_session_store.py`

Stores transcripts as JSONL part files:

```
s3://{bucket}/{prefix}{project_key}/{session_id}/part-{epochMs13}-{rand6}.jsonl
```

Each `append()` writes a new part; `load()` lists, sorts, and concatenates
them.

### Installation

`boto3` is **not** a dependency of `claude-agent-sdk` — install it yourself:

```bash
pip install claude-agent-sdk boto3
```

### Usage

```python
import anyio
import boto3

from claude_agent_sdk import ClaudeAgentOptions, ResultMessage, query
from my_project.stores import S3SessionStore  # your copy of this file

store = S3SessionStore(
    bucket="my-claude-sessions",
    prefix="transcripts",
    client=boto3.client("s3", region_name="us-east-1"),
)


async def main() -> None:
    async for message in query(
        prompt="Hello!",
        options=ClaudeAgentOptions(session_store=store),
    ):
        # Messages are mirrored to S3 automatically.
        if isinstance(message, ResultMessage) and message.subtype == "success":
            print(message.result)


anyio.run(main)
```

### Resume from S3

```python
async for message in query(
    prompt="Continue where we left off",
    options=ClaudeAgentOptions(
        session_store=store,
        resume="previous-session-id",
    ),
):
    ...
```

### Retention

This adapter never deletes objects on its own. Configure an
[S3 lifecycle policy](https://docs.aws.amazon.com/AmazonS3/latest/userguide/object-lifecycle-mgmt.html)
on your bucket/prefix to expire transcripts according to your compliance
requirements.

`delete()` is implemented (removes all parts for a session) but is only
called when you invoke `delete_session_via_store()` from the SDK.

Local-disk transcripts under `CLAUDE_CONFIG_DIR` are swept independently by
the CLI's `cleanupPeriodDays` setting.

### Tests

Unit tests use [`moto`](https://github.com/getmoto/moto) to mock S3
in-process:

```bash
pytest tests/test_example_s3_session_store.py -v
```

### Live S3 end-to-end

To run the live e2e suite against a real S3-compatible backend, set the
`SESSION_STORE_S3_*` env vars and the tests will un-skip. For a quick local
MinIO:

```bash
docker run -d -p 9000:9000 minio/minio server /data
# create the bucket once:
docker run --rm --network host minio/mc \
    sh -c 'mc alias set local http://localhost:9000 minioadmin minioadmin && mc mb local/test'

SESSION_STORE_S3_ENDPOINT=http://localhost:9000 \
SESSION_STORE_S3_BUCKET=test \
SESSION_STORE_S3_ACCESS_KEY=minioadmin \
SESSION_STORE_S3_SECRET_KEY=minioadmin \
    pytest tests/test_example_s3_session_store_live.py -v
```

Each run uses a random key prefix and deletes everything under it on
teardown.

This mirrors the S3 reference adapter in the TypeScript SDK's
[`examples/session-stores/s3/`](https://github.com/anthropics/claude-agent-sdk-typescript/tree/main/examples/session-stores/s3).

---

## Redis — `redis_session_store.py`

Backed by [`redis-py`](https://github.com/redis/redis-py)'s `redis.asyncio`
client.

### Installation

```bash
pip install claude-agent-sdk redis
```

### Usage

```python
import redis.asyncio as redis
from claude_agent_sdk import ClaudeAgentOptions, ResultMessage, query

from redis_session_store import RedisSessionStore

store = RedisSessionStore(
    client=redis.Redis(host="localhost", port=6379, decode_responses=True),
    prefix="transcripts",
)

async for message in query(
    prompt="Hello!",
    options=ClaudeAgentOptions(session_store=store),
):
    if isinstance(message, ResultMessage) and message.subtype == "success":
        print(message.result)
```

The client **must** be created with `decode_responses=True` — the adapter
`json.loads` each `LRANGE` element and expects `str`, not `bytes`.

### Key scheme

```
{prefix}:{project_key}:{session_id}             list   — main transcript entries (JSON each)
{prefix}:{project_key}:{session_id}:{subpath}   list   — subagent transcript entries
{prefix}:{project_key}:{session_id}:__subkeys   set    — subpaths under this session
{prefix}:{project_key}:__sessions               zset   — session_id → mtime(ms)
```

Each `append()` is an `RPUSH` plus an index update in a single `MULTI`;
`load()` is `LRANGE 0 -1`.

### Retention

This adapter never expires keys on its own. Configure
[Redis key expiration](https://redis.io/docs/latest/commands/expire/) or a
scheduled sweep on your prefix to expire transcripts according to your
compliance requirements.

`delete()` is implemented (cascades to subpath lists and index entries) but is
only called when you invoke `delete_session_via_store()` from the SDK.

Local-disk transcripts under `CLAUDE_CONFIG_DIR` are swept independently by the
CLI's `cleanupPeriodDays` setting.

### Resume from Redis

```python
async for message in query(
    prompt="Continue where we left off",
    options=ClaudeAgentOptions(
        session_store=store,
        resume="previous-session-id",
    ),
):
    ...
```

### Tests

Unit tests use [`fakeredis`](https://github.com/cunla/fakeredis-py) to mock
Redis in-process:

```bash
pytest tests/test_example_redis_session_store.py -v
```

### Live Redis end-to-end

A second test module exercises the adapter against a **real** Redis server.
It is skipped unless `SESSION_STORE_REDIS_URL` is set:

```bash
docker run -d -p 6379:6379 redis:7-alpine
SESSION_STORE_REDIS_URL=redis://localhost:6379/0 \
    pytest tests/test_example_redis_session_store_live.py -v
```

Each run writes under a random `test-{hex}` prefix and `SCAN`/`DEL`s it on
teardown.

This mirrors the `RedisSessionStore` reference implementation from the
TypeScript SDK.

---

## Postgres — `postgres_session_store.py`

Backed by [`asyncpg`](https://github.com/MagicStack/asyncpg), the native
asyncio Postgres driver.

### Installation

```bash
pip install claude-agent-sdk asyncpg
```

### Usage

```python
import asyncpg
from claude_agent_sdk import ClaudeAgentOptions, ResultMessage, query

from postgres_session_store import PostgresSessionStore

pool = await asyncpg.create_pool("postgresql://...")
store = PostgresSessionStore(pool=pool)
await store.create_schema()  # idempotent CREATE TABLE IF NOT EXISTS

async for message in query(
    prompt="Hello!",
    options=ClaudeAgentOptions(session_store=store),
):
    if isinstance(message, ResultMessage) and message.subtype == "success":
        print(message.result)
```

### Schema

One row per transcript entry; `seq` (a `bigserial`) orders entries within a
`(project_key, session_id, subpath)` key:

```sql
CREATE TABLE IF NOT EXISTS claude_session_store (
  project_key text   NOT NULL,
  session_id  text   NOT NULL,
  subpath     text   NOT NULL DEFAULT '',
  seq         bigserial,
  entry       jsonb  NOT NULL,
  mtime       bigint NOT NULL,
  PRIMARY KEY (project_key, session_id, subpath, seq)
);
CREATE INDEX IF NOT EXISTS claude_session_store_list_idx
  ON claude_session_store (project_key, session_id) WHERE subpath = '';
```

`append()` is a single multi-row `INSERT ... SELECT unnest($entries::jsonb[])`;
`load()` is `SELECT entry ... ORDER BY seq`.

Note: this schema differs from the TypeScript SDK's Postgres reference adapter
(which defaults to table `claude_session_entries`, uses `NULL` rather than
`''` as the main-transcript subpath sentinel, and stores `created_at
TIMESTAMPTZ` rather than epoch-ms `mtime`). Sharing one Postgres table across
the two SDKs requires aligning on a single schema first.

### JSONB key ordering

Entries are stored as `jsonb`, which **reorders object keys** on read-back
(shorter keys first, then by byte order). This is explicitly allowed by the
`SessionStore` contract — `load()` requires *deep-equal*, not *byte-equal*,
returns. The SDK never byte-compares stored entries, and the `*_from_store`
read helpers hoist `"type"` to the first key when re-serializing so the SDK's
lite-parse tag scan still works. If you need byte-stable storage, switch the column
to `json` (preserves text as-is) or `text`.

### Retention

This adapter never deletes rows on its own. Add a scheduled
`DELETE FROM claude_session_store WHERE mtime < $cutoff` (or partition the
table by `mtime`) to expire transcripts according to your compliance
requirements.

`delete()` is implemented (cascades to subpath rows) but is only called when
you invoke `delete_session_via_store()` from the SDK.

Local-disk transcripts under `CLAUDE_CONFIG_DIR` are swept independently by the
CLI's `cleanupPeriodDays` setting.

### Resume from Postgres

```python
async for message in query(
    prompt="Continue where we left off",
    options=ClaudeAgentOptions(
        session_store=store,
        resume="previous-session-id",
    ),
):
    ...
```

### Live Postgres end-to-end

There is no in-process Postgres mock comparable to `moto`/`fakeredis`, so the
Postgres tests run **live-only** against a real server. They skip
automatically unless `SESSION_STORE_POSTGRES_URL` is set:

```bash
docker run -d -p 5432:5432 -e POSTGRES_PASSWORD=postgres postgres:16-alpine

SESSION_STORE_POSTGRES_URL=postgresql://postgres:postgres@localhost:5432/postgres \
    pytest tests/test_example_postgres_session_store.py -v
```

Each run creates a random-suffixed table and `DROP`s it on teardown, so the
target database is left clean.
